4 min read

Advancing your firm’s AI maturity

4 min read
49 min remaining

Two investment firms can equip the same number of people with access to Claude and see different results. What an analyst gets from Claude depends on what the firm has built around it: which systems Claude can read and write, how much of the work it is trusted to finish, and whether the team’s best methods are written down where everyone can run them. In the deployments we see, impact grows with the complexity of the work Claude can do, and that complexity grows with the access and trust the firm has extended to Claude. The maturity model below makes the progression visible: where your firm stands today, and what it needs to do to get to the next level.

the AI maturity curve

Individual tasks. People prompt Claude on single tasks, with connectors to their own tools. To move up, senior people write the team’s methods down as skills.

Team workflows. The team’s expertise is written as skills and plugins that everyone runs. To move up, the firm connects Claude to the team’s systems, records baselines, and builds evals from the team’s real work.

Department KPIs. Departments rebuild workflows as plugins or managed agents tied to a KPI, and Claude does the work while a person checks it. To move up, the evals show the agent meets the owner’s standard, and governance covers who publishes skills, what data each workflow reaches, and who owns the results.

Core business processes. Claude runs the process, and a person reviews the exceptions and approves the results before they're acted on.

Firms hand work to Claude in stages. Once the evals indicate that the agent’s work has met the standard set by the owner, each process moves to the next stage. In every example we outline in this guide, the assumption is that a person reviews and approves the work before it goes to a client, gets filed, or is acted on.

Most firms start by giving employees a chat assistant, which they can use for drafting emails or doing research. The firms that move up the ladder connect Claude to the systems their teams use and trust it with more complex work. Employees build fluency, from using Claude on single tasks to running several workflows in parallel. At the higher levels, departments rebuild workflows as plugins or managed agents tied to a KPI. The end state is Claude running a process end to end, with a person checking the exceptions and a sample of the rest.

Firms need to establish governance that supports who can publish skills, what data each workflow can reach, and who owns the results. This investment continues throughout the life of the program.