3 min read

Back office: Engineering, data, and security

3 min read
12 min remaining

Engineering and data teams build the systems the other teams’ agents depend on, and they work with Claude more than any other team. They write code with it and rebuild the firm’s systems and data so that agents can work with them too.

Main use cases

Running Claude Code under the firm’s controls

Developers and quants work in Claude Code with per-user attribution, sandboxing, and a shared library of approved skills. Analysts, operators, and support staff are starting to work in it too.

Building systems for agents as well as people

Most systems of record were built for a person looking at a screen. Now, data teams make tick stores, the security master, positions, the deal pipeline, portfolio-company metrics, and data warehouses available to agents as tools, with access set by team and business unit. They connect Claude to these systems through the Model Context Protocol (MCP), and each agent gets only the access its task needs. New systems are designed so that an agent can work with them as easily as a person can.

Modernizing legacy systems

Agents work best on systems they can read, so modernization starts with Claude mapping a legacy system and pulling out the business rules buried in its code. From there, the firm can upgrade the system in place, port it module by module, or rebuild it on a modern architecture. On each path, the firm runs the old and new versions side by side to confirm that the outputs match. Refactors can run overnight as fleets of agents, each in an isolated workspace with a budget cap. Anthropic’s code modernization plugin packages these steps. More ready-made plugins are in the plugin directory and the financial services and knowledge work marketplaces.

Working with Claude across the software lifecycle

Engineers work with Claude at each stage of the software lifecycle. It writes code along with unit and smoke tests, reviews changes, and checks them for security issues. Security teams work with it in red-team, blue-team, and purple-team exercises, and agents enrich and triage alerts for the security operations team.

Outcome: Engineering teams build more, and junior engineers start from the house standard. The security team can inspect the controls around Claude.