3 min read

Back office: Investor relations

3 min read
15 min remaining

Investor relations and fundraising teams work with Claude to draft due-diligence questionnaires and investor letters, to prepare for meetings, and to produce materials.

Main use cases

Drafting questionnaires from a governed answer bank

Claude drafts each answer to due-diligence questionnaires and requests for proposal into the allocator’s template, using approved language and prior responses and citing a source for each answer. It routes any questions without an approved answer to subject-matter experts. Claude handles questions about the firm’s own AI governance the same way.

Drafting investor letters and quarterly commentary

Claude drafts investor letters using performance, attribution, portfolio-company updates, and portfolio managers’ notes from the reporting pack. It then follows a Marketing Rule skill to give the draft a first-pass check.

Building decks and factsheets

Claude Design (beta) builds factsheets and one-pagers on the firm’s design system, and Claude Slides (beta) drafts pitchbooks and annual-meeting decks. Both can be exported to PowerPoint or PDF. Claude can also refresh slides in the existing template directly from the Excel pack.

Preparing for meetings and handling investor requests

Before an allocator meeting, an agent compiles the relationship history, recent communications, and likely questions. Afterward, it logs the notes and follow-ups in the CRM. When investors request exposure cuts, look-through data, or capital-account reports, Claude prepares them in the investor’s template using systems of record.

Outcome: Questionnaires and data requests go out sooner, in consistent, sourced language. Teams produce decks and factsheets in-house.