3 min read

Front office: Portfolio management and deals

3 min read
33 min remaining

Portfolio managers, and the deal partners who lead transactions at private-markets firms, work with Claude as a chief of staff for the book or the portfolio. Claude ranks the morning’s news by exposure, answers questions about positions and portfolio companies, and runs scenarios in the analyst’s model, so sizing and pricing decisions are based on the team’s numbers.

Main use cases

Generating a morning brief, ranked by exposure

A scheduled task runs overnight, compiling market updates that affect the book: news, broker commentary, pre-market moves, portfolio-company updates, and model changes. It ranks them by position size and move, and sends a one-page brief to the team’s preferred channel, such as email, Slack, or a dashboard, all before the day starts.

Answering questions about positions and portfolio companies

In Claude Enterprise, portfolio managers and deal partners can ask questions in plain English, such as “What’s my beta-adjusted net in European cyclicals?” or “Which portfolio companies are behind plan this quarter?” Claude answers using context from the firm’s position, portfolio, and risk systems through connectors, inside a project scoped to that team.

Running what-if scenarios in the analyst’s model

For a scenario like “gross margin down 200 basis points and the buyback halves” or “exit at 9x in year four,” Claude flexes the drivers in the analyst’s Excel model and lists exactly which cells changed. The team can check the math cell by cell and focus the discussion on whether the assumptions hold.

Checking diligence files for completeness

Before an idea or a deal reaches committee, Claude reads the associate’s diligence file against the firm’s checklist and past deals and lists what’s missing, thin, or unsupported. The partner’s review starts from that list.

Creating dashboards on demand

Portfolio managers ask Claude for interactive dashboards built on the firm’s connected data, such as cross-asset moves around an event or a roll-up of portfolio-company metrics.

Outcome: Portfolio managers and deal partners spend the first hour of the day on the brief’s top-ranked positions and companies, and Claude answers scenario questions in the analyst’s model.