3 min read

Front office: Quantitative research

3 min read
36 min remaining

Quantitative research is a natural fit for Claude Code because most of a researcher’s work is writing and running code, data is structured, and the feedback loop is a backtest on historical data. Researchers work with Claude Code against internal libraries and backtesters, hand it papers to replicate, and increasingly run fleets of agents that generate, implement, and score signals.

Main use cases

Exploring and backtesting signals in the firm’s data and tools

Claude Code runs inside the research codebase with a standing brief that describes the data catalog, the backtester, and the coding conventions. At the start of a session, Claude checks a new dataset for gaps, survivorship, and point-in-time integrity. Then it explores feature-engineering ideas, codes the signal, writes the data-quality checks, runs the backtest, and reports Sharpe, drawdown, and turnover in the tear sheet. Researchers often run several sessions in parallel, asking Claude Code for quick answers, as well as for long, careful analysis.

Replicating papers on internal data

When researchers give Claude Code a paper as a PDF, it reconstructs the methodology against internal data, tries to reproduce the result, runs out-of-sample and robustness checks, and writes a verdict with the code ready for review. Researchers used to put off replication until they had bandwidth to take it on; with Claude Code, they receive a first pass the same day they hand over the paper.

Running the research loop with agents

A planner agent proposes hypotheses and researcher agents write and test signal code in isolated copies of the codebase. An evaluator agent scores each signal against the firm’s criteria, using multiple-testing controls and a holdout set that the agents can’t access. The researchers review the scored signals and decide which to pursue.

Querying an analyst assistant in plain English

Some firms have built in-house analyst assistants on Claude. Analysts ask questions in plain English, and the assistant writes the Python, builds the charts, and iterates on the analysis. Systematic managers pair it with batch pipelines that turn their archives of filings, transcripts, and news into features.

Outcome: Researchers spend more of their time judging which ideas deserve capital, because Claude handles more of the data exploration, feature engineering, and testing. Every trial is logged, so the reported statistics are adjusted for the number of tests run.