3 min read

Front office: Research and diligence

3 min read
39 min remaining

Analysts and deal teams work with Claude as the first reader across their coverage universe, including filings, transcripts, broker notes, expert calls, data rooms, and the firm’s own research history. Claude can update models, use connectors to pull the data it needs, and run scheduled tasks overnight.

Main use cases

Updating and building models in Excel

Analysts can ask Claude to roll a coverage model forward from the 10-Q, rebuild a broker’s hard-coded sheet as live formulas, or add a sensitivity tab. Deal teams can ask for leveraged-buyout models, credit models, or cap tables, built from confidential information memorandums (CIMs) and data rooms. Claude edits workbooks directly and cites the cells behind each answer.

Processing events overnight

On earnings night, a scheduled agent reads the release, transcript, and filings through connectors. It compares the results with consensus and with the team’s model, updates the model, and drafts a first-take note, so the analyst starts the day with a marked-up model and a note to edit. Anthropic’s financial services plugins are a starting point for these steps.

Researching the team’s archives

Because Claude Enterprise connects to internal document search, vendor data, and the research management system, teams get answers that cite multiple sources. Connectors that each person signs in to use that person’s existing permissions, so Claude reaches only the documents that person has access to. Private-markets teams ask Claude to get them up to speed on a new investment and to track portfolio performance.

Conducting deep research, diligence, and red-teaming

For open questions, such as sizing a market or assessing a founding team, an agent breaks the question into subquestions, searches independent sources for evidence, and returns a cited report or a diligence checklist with findings. Before a pitch or an investment-committee meeting, Claude can follow a red-team skill to argue the bear case against the team’s own thesis.

Outcome: Analysts and deal teams can cover more names and deals. After an earnings release or another company event, Claude updates the model and drafts a first-take note for the analyst to review before the market opens. Analysts can search the team’s past notes and models.