3 min read

How the work is controlled

3 min read
9 min remaining

Access follows existing permissions

Connectors that each person signs in to use that person's existing permissions, so Claude reaches only what that person can. Each agent gets only the access its task needs, set by team and business unit. At multi-manager firms, skills and memory are kept separate for each pod.

Exact calculations run as code

Limit checks, fee calculations, and reconciliations run as deterministic code that can be tested and audited. Claude writes the code and the tests, and explains what the code flags.

Agents stay out of production paths

Agents that investigate execution problems work with read-only access and stay out of the latency-critical path. Fixes are proposed as pull requests for an engineer to review.

A person signs off

Claude doesn't provide investment, legal, tax, or compliance advice, and each firm remains responsible for its decisions and regulatory obligations. A person reviews and approves the work before it goes to a client, gets filed, or is acted on. Evals show when a process is ready for the next stage, and when a new model can take over.

Everything is recorded

Prompts and responses go to the firm’s compliance archive through its cloud logging or Anthropic’s Compliance API (on Enterprise plans). Agents log the reasoning behind what they produce, and Claude Code runs with per-user attribution and sandboxing.

Where to start

Pick one process.

Choose one the team already measures. Reconciliation, the month-end close, and the earnings-night model update are common first choices.

Record the baseline.

Write down how long the work takes today and how often it’s right.

Build the eval and write the skill.

Build the test set from the team’s real work, and have the people who do the work best write down how they do it.

Connect the systems and name the owners.

Give Claude access to the systems the process touches, and name an owner for the skill, the eval, and the results.

Move up a stage when the evals say so.

Then pick the next process.