3 min read

Middle office: Compliance and legal

3 min read
24 min remaining

Compliance teams work with Claude to prepare alert queues, review expert-call transcripts, answer policy questions, run a first pass on marketing materials, and track regulatory change. Counsel ask it to review trading and deal agreements and side letters, and to draft answers to the business's questions about fund documents for counsel to review.

Main use cases

Reviewing surveillance alerts and expert-call transcripts

Surveillance systems flag trades and messages that might break a rule, and most flags turn out to be false alarms. Claude reads each flagged item, rates how likely it is to be a real problem, and drafts a recommendation to close or escalate it, with the reasons why. The compliance officer makes the call from that write-up. Claude also flags possible material nonpublic information (MNPI) in expert-call transcripts for the compliance officer to review.

Relaying pre-clearance decisions and answering policy questions

Employees ask Claude, “Can I trade this?” The firm’s pre-clearance system checks the restricted list and holding-period rules and makes the decision, and Claude relays the outcome and logs the exchange. The same assistant can also answer questions about the compliance manual, citing its sources.

Reviewing agreements and tracking investor obligations

Claude checks trading and deal agreements against the firm’s playbook, flags deviations, and drafts redlines. Anthropic’s open-source legal plugin for Claude and Claude Code includes a ready-made command for this review. For side letters and limited partnership agreements (LPAs), Claude extracts the terms into an obligations matrix, which the team uses for most-favored-nation elections, fee checks, and investor reporting.

Keeping records of AI use, reviewing marketing materials, and tracking regulatory change

The firm captures prompts and responses in its compliance archive, through its cloud logging or Anthropic’s Compliance API (on Enterprise plans). Claude gives outbound decks and letters a first-pass check against the SEC Marketing Rule and maps new regulatory releases to the compliance calendar and the policies they affect.

Outcome: Compliance officers can focus on deciding cases instead of assembling them, counsel can spend more of their time on negotiation, and the firm has a record of its AI use.