3 min read

Middle office: Operations

3 min read
21 min remaining

Operations work suits agents because it’s high-volume and rule-bound, and teams already measure it. Agents investigate breaks and watch shared inboxes, and the operations team directs their work. Reconciliation is the usual place to start.

Main use cases

Reconciling positions and investigating breaks

A scheduled agent pulls files from prime brokers, administrators, exchanges, and custodians, or on-chain balances, and code matches the positions, trades, and cash. For each break, the agent checks how similar breaks were resolved before, opens a case, and drafts the follow-up.

Handing shared-inbox triage to an agent

The operations team has an agent watch its shared mailboxes. The agent sorts and routes incoming requests, answers routine internal ones from systems of record, and escalates anything close to its deadline to the team.

Checking reports, notices, and confirms against the firm’s records

Claude compares broker and administrator statements against internal numbers and cites each discrepancy by page. It turns notices, confirms, and portfolio-company reporting packs into structured terms, checks them against the firm’s records, and flags mismatches for the team.

Briefing the team before market open

By the time the desk arrives, Claude has drafted a one-page brief covering overnight breaks, fails, margin calls, escalations, and the follow-up for each break.

Outcome: The operations team works through the breaks that need judgment, while agents handle routine work like inbox triage and statement checks.