3 min read

Middle office: Risk management

3 min read
27 min remaining

Risk teams are building agents that keep context from one day to the next. A typical agent works with the risk managers on the firm’s data and helps them explain each day’s changes in risk across asset classes.

Main use cases

Drafting daily risk commentary

Each morning, an agent reads positions, sensitivities, and market data, along with the results of the firm’s coded checks against its risk limits, investment guidelines, and concentration limits. It explains what changed by desk and asset class, flags positions close to a limit, and drafts the sign-off commentary. It answers risk managers’ follow-up questions with the context of prior days, and it logs the reasoning behind everything it produces.

Investigating limit breaches

A program checks the firm’s positions against each risk limit and flags any breach or near-breach. For each flag, Claude identifies the trades that caused it, gives a first view of how serious it is, and drafts the escalation for the risk manager to review.

Designing and testing new stress scenarios

Agents propose new coherent scenarios, run each one through the firm’s risk engine, and explain which positions drive the P&L. Risk committees review these scenarios next to the standard set that replays past market events.

Validating models and monitoring counterparties

Claude Code, with read-only access, reproduces model results and compares the documentation against the code for validation reports. Scheduled agents watch ratings, spreads, and news on prime brokers, exchanges, custodians, and other counterparties through credit-data connectors.

Outcome: Risk managers review drafted commentary before they sign off, and can trace each explanation to the data as it stood that morning.