Skip to main content
Products
  • Claude
  • Claude Code
  • Claude Cowork
  • Claude Duet
  • Claude Platform
  • Claude Tag
Specialized
  • Claude Security
  • Claude Science
Capabilities
  • Artifacts
  • Design
  • Connectors
  • Plugins
  • Skills
Extensions
  • Claude in Chrome
  • Claude for Google Workspace
  • Claude for Microsoft 365
Models
  • Mythos (including Fable)
  • Opus
  • Sonnet
  • Haiku
Import to Claude
Download apps
Login (opens in new tab)
Build with
  • Claude Code
  • Claude Platform
  • Claude Ship
  • Code Review
  • Managed Agents
For developers
  • Changelog
  • Claude Academy
  • Community
  • Cookbooks
  • Developer blog
  • Platform Docs
Developer docs
Console
Enterprise
  • Overview
  • Claude Code for Enterprise
  • Claude Platform
  • Claude Ship
Use Cases
  • AI Agents
  • Coding
  • Commerce
Departments
  • Customer support
  • Cybersecurity
  • Legal
  • Sales
Industries
  • Financial advisors
  • Financial services
  • Government
  • Healthcare
  • Higher education
  • K-12 teachers
  • Life sciences
  • Manufacturing
  • Nonprofits
Browse marketplace
Customers
Contact sales
Insights
  • Resources
  • Articles
  • Webinars
  • Customer stories
  • Marketplace
  • Anthropic news
Learn
  • Claude Academy
  • Courses
  • Tutorials
  • Use cases
Connect
  • Events
  • Community
  • Overview
  • API
Login
Contact salesTry Claude

Claude Resources

HomeArticlesGuidesWebinarsVideos
HomeArticlesGuidesWebinarsVideos
Chapter 17

Resources

Chapter 17
2 min remaining

Webinars and walkthroughs for investment teams

Webinar: Claude for Investing Teams

Webinar: Claude for Financial Services: Putting agents to work

Webinar: Inside Claude for Financial Advisors

Webinar: Best Practices: Claude for Excel and Claude for PowerPoint

Update your financial model after earnings

Set up and scale Claude at your firm

Claude for Financial Services

Anthropic’s financial services plugins

Connectors and plugins directory

Claude for Microsoft 365

Code modernization with Claude Code

Claude Managed Agents documentation

Compliance API documentation

Claude Enterprise Administrator Guide

A guide to cost visibility and control in Claude

Deploying Claude Across Your Organization

Security and compliance documentation


Ready to roll out Claude at your firm?

Download now
(opens in new tab)
Contact sales

4 min read

The Claude stack on the buy side

Next guide | 38 min read

Claude Science product guide

© 2026 Anthropic PBC

Products

  • Claude
  • Claude Code
  • Claude Cowork
  • Claude Duet
  • Claude Tag
  • Claude Science
  • Claude Security
  • Claude Ship
  • Code Review
  • Download app
  • Pricing
  • Log in

Capabilities

  • Artifacts
  • Design
  • Connectors
  • Plugins
  • Skills

Extensions

  • Claude in Chrome
  • Claude for Google Workspace
  • Claude for Microsoft 365

Models

  • Mythos (including Fable)
  • Opus
  • Sonnet
  • Haiku

Enterprise

  • Overview
  • Claude Code for Enterprise

Departments

  • Customer support
  • Cybersecurity
  • Legal
  • Sales

Industries

  • Financial advisors
  • Financial services
  • Government
  • Healthcare
  • Higher education
  • K-12 teachers
  • Life sciences
  • Manufacturing
  • Nonprofits
  • Small business

Programs

  • Campus
  • Frontier Academy
  • Scientists
  • Startups

Developers

  • Developer docs
  • Developer blog
  • Community
  • Console
  • Engineering at Anthropic

Platform

  • Overview
  • Marketplace
  • Claude on AWS
  • Google Cloud
  • Microsoft Foundry
  • Managed Agents

Resources

  • Overview
  • Articles
  • Webinars
  • Claude partner network
  • Claude Academy
  • Customer stories
  • Events
  • Powered by Claude
  • Service partners

Help and security

  • Availability
  • Check files
  • Regional compliance
  • Report abuse
  • Security and compliance
  • Status
  • Support center

Company

  • Anthropic
  • Careers
  • Policy
  • Research
  • Anthropic news
  • Policy on the AI Exponential
  • Responsible Scaling Policy
  • Transparency

Terms and policies

  • Privacy policy
  • Responsible disclosure policy
  • Terms of service: Commercial
  • Terms of service: Consumer
  • Terms of Service: US K-12
  • Data Processing Agreement: US K-12
  • Usage Policy

Products

  • Claude
  • Claude Code
  • Claude Cowork
  • Claude Duet
  • Claude Tag
  • Claude Science
  • Claude Security
  • Claude Ship
  • Code Review
  • Download app
  • Pricing
  • Log in

Capabilities

  • Artifacts
  • Design
  • Connectors
  • Plugins
  • Skills

Extensions

  • Claude in Chrome
  • Claude for Google Workspace
  • Claude for Microsoft 365

Models

  • Mythos (including Fable)
  • Opus
  • Sonnet
  • Haiku

Enterprise

  • Overview
  • Claude Code for Enterprise

Departments

  • Customer support
  • Cybersecurity
  • Legal
  • Sales

Industries

  • Financial advisors
  • Financial services
  • Government
  • Healthcare
  • Higher education
  • K-12 teachers
  • Life sciences
  • Manufacturing
  • Nonprofits
  • Small business

Programs

  • Campus
  • Frontier Academy
  • Scientists
  • Startups

Developers

  • Developer docs
  • Developer blog
  • Community
  • Console
  • Engineering at Anthropic

Platform

  • Overview
  • Marketplace
  • Claude on AWS
  • Google Cloud
  • Microsoft Foundry
  • Managed Agents

Resources

  • Overview
  • Articles
  • Webinars
  • Claude partner network
  • Claude Academy
  • Customer stories
  • Events
  • Powered by Claude
  • Service partners

Help and security

  • Availability
  • Check files
  • Regional compliance
  • Report abuse
  • Security and compliance
  • Status
  • Support center

Company

  • Anthropic
  • Careers
  • Policy
  • Research
  • Anthropic news
  • Policy on the AI Exponential
  • Responsible Scaling Policy
  • Transparency

Terms and policies

  • Privacy policy
  • Responsible disclosure policy
  • Terms of service: Commercial
  • Terms of service: Consumer
  • Terms of Service: US K-12
  • Data Processing Agreement: US K-12
  • Usage Policy

© 2026 Anthropic PBC


Add to Preferred Sources