4 min read

The AI investment firm in practice

4 min read
45 min remaining

Most investment firms now use AI. The firms getting the most from it organize their work around six best practices.

A firm already has an edge in its proprietary data, house methods, and the judgment of its senior people. But senior people only have so many hours. When they write down how they work, Claude can apply their methods to more names, deals, and decisions than they could cover alone, and draw on more sources for each one. To do that, the firm needs connected data, methods written as skills, evals that score the agent’s work, and a memory of past work. All of it belongs to the firm, and teams refine it as they work. Each new model starts from everything the firm has built.

Practices at leading firms

Record baselines

Before an agent takes on a core process, the firm records how long the work takes the people doing it today and how often they get it right, with measures like days to close the books or hours to get from an earnings print to a position.

Test agents on the team’s work

For each core process, the team builds a test set from its real work and scores the agent against a human baseline or a desired output. These scored tests, called evals, show when an agent can be trusted with more and which model should run a task. When a new model comes out, the same evals show whether it’s ready to adopt.

Write down methods as skills

Senior people write down how they build a model or clear a break as a skill (a set of instructions that Claude follows much like an employee would). Once a skill is written down, the whole team can work from it and the firm can improve it over time. Because the skills encode the firm’s best practices, junior employees don’t have to start from zero and senior ones spend more of their time on judgment calls and coaching than on checking their work.

Redesign roles for human-agent work

Leading firms expand existing roles and add new ones, such as skill authors, eval owners, and agent operators, and they rethink how junior staff learn the job. Because an agent can take a task through several steps, handoffs between people, within a team or between teams, become simpler.

Have Claude write the code for calculations that must be exact

Some tasks are rule-based calculations with exactly one right answer, such as whether a position breaches a risk limit or how much an investor owes in fees. These tasks run as deterministic code, so the same data always gets the same answer, and the logic can be tested and audited. Claude can write that program and the tests that check it. When the program flags a problem, such as a limit breach, Claude looks into it and explains which trades caused it.

Switch to a new model once it matches the current one on evals

When a new model is released, firms run the same evals and compare its work with the current model’s. They keep skills current and connect Claude to their data providers and internal systems, so these evals run smoothly. If the scores hold, they upgrade to the new model; if the scores drop, they adjust the instructions and skills and test again until the new model meets or exceeds the performance of its predecessor.