Chapter 16

The Claude stack on the buy side

Chapter 16
6 min remaining

Different teams or groups within a firm work with different Claude products: Claude Code for everyone who writes code, the Claude app and Claude for Microsoft 365 for investment and operations staff, Claude Enterprise with financial-data connectors for research, and the Claude Agent SDK (software development kit) for the agents the firm builds itself.

Claude products

Claude Code

Engineers work with Claude Code in the firm’s codebase from the terminal, a code editor, the browser, or Slack. They ask it to map a repository or modernize legacy code, and it can turn a ticket into a pull request with changes across many files.

Claude and Claude Enterprise

In Claude Enterprise, teams ask questions across the firm’s research, data, and documents and get answers with citations. Analysts ask Claude to get them up to speed on a name or draft a first take. Claude can also take on longer tasks as an agent when someone gives it a goal, such as the overnight earnings run or a due-diligence questionnaire. It shows each step as it works across files and the browser, and it can run tasks on a schedule. On Enterprise plans, an owner turns on cloud sessions for the teams that need them, so scheduled tasks can run overnight with no one at a desk. Anthropic’s financial services plugins add finance skills and connectors for data providers such as FactSet, S&P Global, LSEG, Morningstar, PitchBook, and Moody’s, though each provider may require its own subscription. Other connectors link Claude to Snowflake, Databricks, and the firm’s own systems through the Model Context Protocol (MCP).

Claude for Microsoft 365

Claude for Microsoft 365 works inside Excel, PowerPoint, and Word. It builds and edits models while keeping formula relationships intact, cites the cells behind its answers, and traces errors to their root cause. When an analyst moves from the model to a memo or a deck, Claude keeps the context.

Claude Design and Claude Slides

From a person’s description, Claude Design builds a first draft of a one-pager or prototype on the firm’s design system. For presentations, Claude Slides drafts the deck from notes, reports, or earlier work in a conversation. Drafts from either can be exported to PowerPoint or PDF. Both are in beta, and Enterprise admins choose when to turn them on.

Claude Agent SDK and Claude Managed Agents

The Claude Agent SDK packages the agent loop behind Claude Code as a library, so the firm’s developers can build their own agents for research, risk, reconciliation, or surveillance that work with the firm’s data and follow its methods. The firm can run those agents in its own environment or have Anthropic host them through Claude Managed Agents (beta).

Claude Tag: @Claude in Slack

Claude Tag brings Claude into Slack threads, where several people can work with it at once. Engineers can tag in Claude and the principal engineers involved to triage a break, and an investment team can work through an idea together. Claude reads the thread, answers with the firm’s data, takes on longer tasks, and posts updates in the thread.

Open-source plugins

Anthropic publishes plugins for financial services (equity research, financial analysis, private equity, and fund administration), for legal and finance teams, and for code modernization. Each one is a starting point that the firm can adapt to its house methods.